# Ralph Loop Plugin

Implementation of the Ralph Wiggum technique for iterative, self-referential AI development loops in Claude Code.

## What is Ralph Loop?

Ralph Loop is a development methodology based on continuous AI agent loops. As Geoffrey Huntley describes it: **"Ralph is a Bash loop"** - a simple `while true` that repeatedly feeds an AI agent a prompt file, allowing it to iteratively improve its work until completion.

This technique is inspired by the Ralph Wiggum coding technique (named after the character from The Simpsons), embodying the philosophy of persistent iteration despite setbacks.

### Core Concept

This plugin implements Ralph using a **Stop hook** that intercepts Claude's exit attempts:

```bash
# You run ONCE:
/ralph-loop "Your task description" --completion-promise "DONE"

# Then Claude Code automatically:
# 1. Works on the task
# 2. Tries to exit
# 3. Stop hook blocks exit
# 4. Stop hook feeds the SAME prompt back
# 5. Repeat until completion
```

The loop happens **inside your current session** - you don't need external bash loops. The Stop hook in `hooks/stop-hook.sh` creates the self-referential feedback loop by blocking normal session exit.

This creates a **self-referential feedback loop** where:
- The prompt never changes between iterations
- Claude's previous work persists in files
- Each iteration sees modified files and git history
- Claude autonomously improves by reading its own past work in files

## Quick Start

```bash
/ralph-loop "Build a REST API for todos. Requirements: CRUD operations, input validation, tests. Output <promise>COMPLETE</promise> when done." --completion-promise "COMPLETE" --max-iterations 50
```

Claude will:
- Implement the API iteratively
- Run tests and see failures
- Fix bugs based on test output
- Iterate until all requirements met
- Output the completion promise when done

## Commands

### /ralph-loop

Start a Ralph loop in your current session.

**Usage:**
```bash
/ralph-loop "<prompt>" --max-iterations <n> --completion-promise "<text>"
```

**Options:**
- `--max-iterations <n>` - Stop after N iterations (default: unlimited)
- `--completion-promise <text>` - Phrase that signals completion

### /cancel-ralph

Cancel the active Ralph loop.

**Usage:**
```bash
/cancel-ralph
```

## Prompt Writing Best Practices

### 1. Clear Completion Criteria

❌ Bad: "Build a todo API and make it good."

✅ Good:
```markdown
Build a REST API for todos.

When complete:
- All CRUD endpoints working
- Input validation in place
- Tests passing (coverage > 80%)
- README with API docs
- Output: <promise>COMPLETE</promise>
```

### 2. Incremental Goals

❌ Bad: "Create a complete e-commerce platform."

✅ Good:
```markdown
Phase 1: User authentication (JWT, tests)
Phase 2: Product catalog (list/search, tests)
Phase 3: Shopping cart (add/remove, tests)

Output <promise>COMPLETE</promise> when all phases done.
```

### 3. Self-Correction

❌ Bad: "Write code for feature X."

✅ Good:
```markdown
Implement feature X following TDD:
1. Write failing tests
2. Implement feature
3. Run tests
4. If any fail, debug and fix
5. Refactor if needed
6. Repeat until all green
7. Output: <promise>COMPLETE</promise>
```

### 4. Escape Hatches

Always use `--max-iterations` as a safety net to prevent infinite loops on impossible tasks:

```bash
# Recommended: Always set a reasonable iteration limit
/ralph-loop "Try to implement feature X" --max-iterations 20

# In your prompt, include what to do if stuck:
# "After 15 iterations, if not complete:
#  - Document what's blocking progress
#  - List what was attempted
#  - Suggest alternative approaches"
```

**Note**: The `--completion-promise` uses exact string matching, so you cannot use it for multiple completion conditions (like "SUCCESS" vs "BLOCKED"). Always rely on `--max-iterations` as your primary safety mechanism.

## Philosophy

Ralph embodies several key principles:

### 1. Iteration > Perfection
Don't aim for perfect on first try. Let the loop refine the work.

### 2. Failures Are Data
"Deterministically bad" means failures are predictable and informative. Use them to tune prompts.

### 3. Operator Skill Matters
Success depends on writing good prompts, not just having a good model.

### 4. Persistence Wins
Keep trying until success. The loop handles retry logic automatically.

## When to Use Ralph

**Good for:**
- Well-defined tasks with clear success criteria
- Tasks requiring iteration and refinement (e.g., getting tests to pass)
- Greenfield projects where you can walk away
- Tasks with automatic verification (tests, linters)

**Not good for:**
- Tasks requiring human judgment or design decisions
- One-shot operations
- Tasks with unclear success criteria
- Production debugging (use targeted debugging instead)

## Real-World Results

- Successfully generated 6 repositories overnight in Y Combinator hackathon testing
- One $50k contract completed for $297 in API costs
- Created entire programming language ("cursed") over 3 months using this approach

## Windows Compatibility

The stop hook uses a bash script that requires Git for Windows to run properly.

**Issue**: On Windows, the `bash` command may resolve to WSL bash (often misconfigured) instead of Git Bash, causing the hook to fail with errors like:
- `wsl: Unknown key 'automount.crossDistro'`
- `execvpe(/bin/bash) failed: No such file or directory`

**Workaround**: Edit the cached plugin's `hooks/hooks.json` to use Git Bash explicitly:

```json
"command": "\"C:/Program Files/Git/bin/bash.exe\" ${CLAUDE_PLUGIN_ROOT}/hooks/stop-hook.sh"
```

**Location**: `~/.claude/plugins/cache/claude-plugins-official/ralph-wiggum/<hash>/hooks/hooks.json`

**Note**: Use `Git/bin/bash.exe` (the wrapper with proper PATH), not `Git/usr/bin/bash.exe` (raw MinGW bash without utilities in PATH).

## Learn More

- Original technique: https://ghuntley.com/ralph/
- Ralph Orchestrator: https://github.com/mikeyobrien/ralph-orchestrator

## For Help

Run `/help` in Claude Code for detailed command reference and examples.
