---
description: "Cancel active Ralph Loop"
allowed-tools: ["Bash(test -f .claude/ralph-loop.local.md:*)", "Bash(rm .claude/ralph-loop.local.md)", "Read(.claude/ralph-loop.local.md)"]
hide-from-slash-command-tool: "true"
---

# Cancel Ralph

To cancel the Ralph loop:

1. Check if `.claude/ralph-loop.local.md` exists using Bash: `test -f .claude/ralph-loop.local.md && echo "EXISTS" || echo "NOT_FOUND"`

2. **If NOT_FOUND**: Say "No active Ralph loop found."

3. **If EXISTS**:
   - Read `.claude/ralph-loop.local.md` to get the current iteration number from the `iteration:` field
   - Remove the file using Bash: `rm .claude/ralph-loop.local.md`
   - Report: "Cancelled Ralph loop (was at iteration N)" where N is the iteration value
