---
description: "Explain Ralph Loop plugin and available commands"
---

# Ralph Loop Plugin Help

Please explain the following to the user:

## What is Ralph Loop?

Ralph Loop implements the Ralph Wiggum technique - an iterative development methodology based on continuous AI loops, pioneered by Geoffrey Huntley.

**Core concept:**
```bash
while :; do
  cat PROMPT.md | claude-code --continue
done
```

The same prompt is fed to Claude repeatedly. The "self-referential" aspect comes from Claude seeing its own previous work in the files and git history, not from feeding output back as input.

**Each iteration:**
1. Claude receives the SAME prompt
2. Works on the task, modifying files
3. Tries to exit
4. Stop hook intercepts and feeds the same prompt again
5. Claude sees its previous work in the files
6. Iteratively improves until completion

The technique is described as "deterministically bad in an undeterministic world" - failures are predictable, enabling systematic improvement through prompt tuning.

## Available Commands

### /ralph-loop <PROMPT> [OPTIONS]

Start a Ralph loop in your current session.

**Usage:**
```
/ralph-loop "Refactor the cache layer" --max-iterations 20
/ralph-loop "Add tests" --completion-promise "TESTS COMPLETE"
```

**Options:**
- `--max-iterations <n>` - Max iterations before auto-stop
- `--completion-promise <text>` - Promise phrase to signal completion

**How it works:**
1. Creates `.claude/.ralph-loop.local.md` state file
2. You work on the task
3. When you try to exit, stop hook intercepts
4. Same prompt fed back
5. You see your previous work
6. Continues until promise detected or max iterations

---

### /cancel-ralph

Cancel an active Ralph loop (removes the loop state file).

**Usage:**
```
/cancel-ralph
```

**How it works:**
- Checks for active loop state file
- Removes `.claude/.ralph-loop.local.md`
- Reports cancellation with iteration count

---

## Key Concepts

### Completion Promises

To signal completion, Claude must output a `<promise>` tag:

```
<promise>TASK COMPLETE</promise>
```

The stop hook looks for this specific tag. Without it (or `--max-iterations`), Ralph runs infinitely.

### Self-Reference Mechanism

The "loop" doesn't mean Claude talks to itself. It means:
- Same prompt repeated
- Claude's work persists in files
- Each iteration sees previous attempts
- Builds incrementally toward goal

## Example

### Interactive Bug Fix

```
/ralph-loop "Fix the token refresh logic in auth.ts. Output <promise>FIXED</promise> when all tests pass." --completion-promise "FIXED" --max-iterations 10
```

You'll see Ralph:
- Attempt fixes
- Run tests
- See failures
- Iterate on solution
- In your current session

## When to Use Ralph

**Good for:**
- Well-defined tasks with clear success criteria
- Tasks requiring iteration and refinement
- Iterative development with self-correction
- Greenfield projects

**Not good for:**
- Tasks requiring human judgment or design decisions
- One-shot operations
- Tasks with unclear success criteria
- Debugging production issues (use targeted debugging instead)

## Learn More

- Original technique: https://ghuntley.com/ralph/
- Ralph Orchestrator: https://github.com/mikeyobrien/ralph-orchestrator
