---
description: "Start Ralph Loop in current session"
argument-hint: "PROMPT [--max-iterations N] [--completion-promise TEXT]"
allowed-tools: ["Bash(${CLAUDE_PLUGIN_ROOT}/scripts/setup-ralph-loop.sh:*)"]
hide-from-slash-command-tool: "true"
---

# Ralph Loop Command

Execute the setup script to initialize the Ralph loop:

```!
"${CLAUDE_PLUGIN_ROOT}/scripts/setup-ralph-loop.sh" $ARGUMENTS
```

Please work on the task. When you try to exit, the Ralph loop will feed the SAME PROMPT back to you for the next iteration. You'll see your previous work in files and git history, allowing you to iterate and improve.

CRITICAL RULE: If a completion promise is set, you may ONLY output it when the statement is completely and unequivocally TRUE. Do not output false promises to escape the loop, even if you think you're stuck or should exit for other reasons. The loop is designed to continue until genuine completion.
